# Design Plugin

A design productivity plugin primarily designed for [Cowork](https://claude.com/product/cowork), Anthropic's agentic desktop application — though it also works in Claude Code. Helps with design critique, system management, UX writing, accessibility, research synthesis, and developer handoff. Works with any design team — standalone with your input, supercharged when you connect Figma and other tools.

## Installation

```bash
claude plugin marketplace add anthropics/knowledge-work-plugins
claude plugin install design@knowledge-work-plugins
```

## Commands

Explicit workflows you invoke with a slash command:

| Command | Description |
|---|---|
| `/critique` | Get structured design feedback — usability, visual hierarchy, accessibility, and consistency |
| `/design-system` | Audit, document, or extend your design system — components, tokens, patterns |
| `/handoff` | Generate developer handoff specs — measurements, tokens, states, interactions, and edge cases |
| `/ux-copy` | Write or review UX copy — microcopy, error messages, empty states, onboarding flows |
| `/accessibility` | Run an accessibility audit — WCAG compliance, color contrast, screen reader, and keyboard navigation |
| `/research-synthesis` | Synthesize user research — interviews, surveys, usability tests into actionable insights |

All commands work **standalone** (describe your design or paste screenshots) and get **supercharged** with MCP connectors.

## Skills

Domain knowledge Claude uses automatically when relevant:

| Skill | Description |
|---|---|
| `design-critique` | Evaluate designs for usability, visual hierarchy, consistency, and adherence to design principles |
| `design-system-management` | Manage design tokens, component libraries, and pattern documentation |
| `ux-writing` | Write effective microcopy — clear, concise, consistent, and brand-aligned |
| `accessibility-review` | Audit designs and code for WCAG 2.1 AA compliance |
| `user-research` | Plan, conduct, and synthesize user research — interviews, surveys, usability testing |
| `design-handoff` | Create comprehensive developer handoff documentation from designs |

## Example Workflows

### Getting Design Feedback

```
/critique
```

Share a Figma link, screenshot, or describe your design. Get structured feedback on usability, visual hierarchy, consistency, and accessibility.

### Auditing Your Design System

```
/design-system audit
```

I'll review your component library for consistency, completeness, and naming conventions. Get a report with specific improvement recommendations.

### Writing UX Copy

```
/ux-copy error messages for payment flow
```

Get context-appropriate copy with tone guidance, alternatives, and localization notes.

### Developer Handoff

```
/handoff
```

Share a Figma link and get a complete spec: measurements, design tokens, component states, interaction notes, and edge cases.

### Accessibility Check

```
/accessibility
```

Share a design or URL. Get a WCAG 2.1 AA compliance report with specific issues, severity, and remediation steps.

### Synthesizing Research

```
/research-synthesis
```

Upload interview transcripts, survey results, or usability test notes. Get themes, insights, and prioritized recommendations.

## Standalone + Supercharged

Every command and skill works without any integrations:

| What You Can Do | Standalone | Supercharged With |
|-----------------|------------|-------------------|
| Design critique | Describe or screenshot | Figma MCP (pull designs directly) |
| Design system | Describe your system | Figma MCP (audit component library) |
| Handoff specs | Describe or screenshot | Figma MCP (exact measurements, tokens) |
| UX copy | Describe the context | Knowledge base (brand voice guidelines) |
| Accessibility | Describe or screenshot | Figma MCP, analytics for real usage data |
| Research synthesis | Paste transcripts | User feedback tools (pull raw data) |

## MCP Integrations

> If you see unfamiliar placeholders or need to check which tools are connected, see [CONNECTORS.md](CONNECTORS.md).

Connect your tools for a richer experience:

| Category | Examples | What It Enables |
|---|---|---|
| **Design tool** | Figma | Pull designs, inspect components, access design tokens |
| **User feedback** | Intercom, Productboard | Raw feedback, feature requests, NPS data |
| **Project tracker** | Linear, Asana, Jira | Link designs to tickets, track implementation |
| **Knowledge base** | Notion | Brand guidelines, design principles, research repository |
| **Product analytics** | Amplitude, Mixpanel | Usage data for research synthesis and design decisions |

See [CONNECTORS.md](CONNECTORS.md) for the full list of supported integrations.
